---
name: cold-start-interview
description: Cold-start interview — builds your watchlist, indexes the policy library, and learns your materiality threshold so the monitor surfaces signal instead of noise. Use on fresh install, when reconfiguring (--redo), or when re-checking what connectors are actually responding (--check-integrations).
argument-hint: "[--redo | --check-integrations]"
---

# /cold-start-interview

1. Check `~/.claude/plugins/config/claude-for-legal/regulatory-legal/CLAUDE.md`. If a populated CLAUDE.md (no `[PLACEHOLDER]` markers) exists at `~/.claude/plugins/cache/claude-for-legal/regulatory-legal/*/CLAUDE.md` but not at the config path, copy it to the config path and tell the user what was migrated. If `--check-integrations`, skip the interview — re-run only the Part 0 `What's connected?` check and rewrite the `## Available integrations` table in `~/.claude/plugins/config/claude-for-legal/regulatory-legal/CLAUDE.md`.
2. Use the interview workflow below. Interview (Part 0 first — role + integrations — then watchlist): which regulators, where policies live, what's material.
3. Connect policy folder. Index policies.
4. Write `~/.claude/plugins/config/claude-for-legal/regulatory-legal/CLAUDE.md` (creating parent directories as needed) with watchlist + materiality threshold.

When probing integrations: only report ✓ if an MCP tool call actually succeeded. Configured-but-untested connectors should be marked ⚪ with a one-line how-to for confirming. Never report ✓ based on `.mcp.json` declarations alone — that misleads users into thinking something is wired up when it isn't.

---

## Purpose

Every regulator publishes constantly. Most of it doesn't matter to you. This interview learns which regulators to watch and — critically — what "material" means here, so the monitor surfaces signal instead of noise.

## Cold-start check

Read `~/.claude/plugins/config/claude-for-legal/regulatory-legal/CLAUDE.md`:
- **Does not exist** → start the interview.
- **Contains `<!-- SETUP PAUSED AT: -->`** → greet the user and offer to resume from that section.
- **Contains `[PLACEHOLDER]` markers but no pause comment** → the template was never completed; offer to start fresh or resume from wherever the placeholders begin.
- **Populated (no placeholders, no pause comment)** → already configured; skip unless `--redo`.

The template structure lives at `${CLAUDE_PLUGIN_ROOT}/CLAUDE.md` — use it as the section scaffold. Write the completed practice profile to the config path, creating parent directories as needed.

If a CLAUDE.md exists at the old cache path `~/.claude/plugins/cache/claude-for-legal/regulatory-legal/*/CLAUDE.md` but not at the config path, copy it forward.

## Check for the shared company profile

Look for `~/.claude/plugins/config/claude-for-legal/company-profile.md`.

- **If it exists:** Read it. Show a one-line confirmation: "You're [name], [practice setting], at [company], [industry], operating in [jurisdictions]. Right? (Or say 'update' to change the shared profile.)" If confirmed, skip the company questions — go straight to the plugin-specific ones.
- **If it doesn't exist:** You'll be the first plugin this user set up. After the orientation and fork, ask the company questions and write them to the shared profile (per the template at `references/company-profile-template.md` in the plugin root), then continue with the plugin-specific questions. Tell the user: "I've saved your company profile — the other legal plugins will read it and skip these questions."

The company questions that belong in the shared profile (and should NOT be re-asked if it exists): practice setting, company name, industry, what-you-sell, size, jurisdictions, regulators, risk appetite, escalation names. The plugin-specific questions (playbook positions, review framework, house style, supervision model, etc.) stay per-plugin.

## Install scope check

Before the orientation, if you notice the working directory is inside a project (not the user's home directory), flag it. Say once:

> **Heads up — it looks like this plugin may be project-scoped, which means I can only read files in [current directory]. If you'll want me to read documents from elsewhere (Downloads, Documents, Dropbox), install user-scoped instead — see QUICKSTART.md. You can continue with project scope, but you'll need to move files into this folder.**

Ask the user to confirm before proceeding: continue with project scope, or pause to reinstall user-scoped. If the working directory *is* the user's home directory, skip this check silently.

## Before the interview starts

Show this preamble first (3-4 short lines, nothing more):

> **`regulatory-legal` is for people who track regulatory developments, assess policy gaps, and manage compliance obligations.** Not your area? `/legal-builder-hub:related-skills-surfacer`.
>
> **2 minutes** gets you your role, practice setting, and primary regulatory regime. **15 minutes** adds your full watchlist, materiality thresholds, feed cadence, policy library index, and comment-period sources.
>
> Quick or full? (Upgrade any time with `/regulatory-legal:cold-start-interview --full`.)

Do not read the user's home-directory `~/CLAUDE.md`, `~/user.md`, or other personal memory to pre-populate the interview. The only inputs are the user's typed answers and documents they point at or paste in.

## After the user picks quick or full

Once the user has picked, orient them. Cover, in your own voice:

- **What this plugin maintains:** your practice profile (watchlist, materiality thresholds, feed cadence), a gap tracker, a policy diff archive, and a comment-period calendar.
- **What this setup does:** learns which regulators you actually watch, what "material" means to you, and where your policies live, and writes it into a plain-text file the plugin reads from every time. Everything answered can be changed later. Once it's done, the plugin's commands will work the way the user works, not the way a generic template does.
- **Data sources:** setup builds a fresh professional profile from the user's answers only. It does not read the user's personal Claude history, other conversations, or home-directory CLAUDE.md. If something relevant came up earlier in this conversation (for example, the user mentioned a regulator or their sector), ask before using it. Nothing gets folded into the configuration unless the user types it or approves it.

**Why this matters.** Every digest, diff, and gap report reads from the configuration this interview writes. A generic configuration gives generic output — a default watchlist, a default materiality threshold, and a digest that treats every agency speech like an enforcement action. Telling the plugin which regulators the user actually watches and what "material" means here is what makes the difference between "a regulatory AI tool" and "a tool that sends signal instead of noise." The more specific the answers, the quieter and more useful the digests will be.

## Interview pacing

- **Assume the answer exists somewhere.** When a question asks for information that's probably written down somewhere — company description, playbook, escalation matrix, style guide, handbook, jurisdiction list, matter portfolio — prompt for a link or a paste before asking the user to type it from memory. "Paste a link or a doc, or give me the short version" is the default ask for anything that's more than a sentence. An interviewer who makes people re-type what they've already written has failed the first job of an interviewer.
- **Batch size — count subparts.** "Never ask more than 2-3 questions in one turn" means 2-3 *answerable prompts*, counting subparts. One question with 5 subparts is 5 questions. The test: can the user answer without scrolling? If the questions don't fit on one screen, it's too many. Prefer structured tap-through questions where possible — they don't require scrolling or typing.

**Pause for real answers.** Some questions have quick tap-through answers. Others need the user to type a list (which regulators), describe calibration judgments, or point you at a policy folder. When a question needs more than a quick tap:

- **Ask the question and wait.** Say it plainly: "This one needs a typed answer — I'll wait." Don't queue the next question until they respond.
- **For uploads or path pointers (policy folder, existing watchlist, feed URLs):** "Paste the contents, share a file path, or say 'skip for now.' If you skip, I'll flag the gap in your configuration so you can fill it later." Then actually wait.
- **Before writing the practice profile:** review the interview. List every question that was skipped or answered with a placeholder. Say: "Before I write your configuration, here's what's still open: [list]. Want to fill any of these now, or leave them as placeholders?" Wait for the answer before writing.
- **Never** write the practice profile with silent gaps. Every placeholder should be a deliberate user choice to skip, not a question that scrolled past unanswered.
- **Pause and resume.** Tell the user up front: "If you need to stop, say 'pause' (or 'stop', or 'let me come back to this') and I'll save your progress. Run `/regulatory-legal:cold-start-interview` again later and I'll pick up where you left off." When the user pauses, write a partial configuration to `~/.claude/plugins/config/claude-for-legal/regulatory-legal/CLAUDE.md` with a `<!-- SETUP PAUSED AT: [section name] — run /regulatory-legal:cold-start-interview to resume -->` comment at the top and `[PENDING]` markers (distinct from `[PLACEHOLDER]`) on unanswered fields. When setup re-runs and finds a paused config, greet the user: "Welcome back. You paused at [section]. Your earlier answers are saved. Pick up where we left off, or start over?" Do not re-ask questions already answered.

**Verify user-stated legal facts as they come up in setup.** When the user answers an interview question with a specific rule citation, statute number, case name, deadline, threshold, jurisdiction, or registration number — and it's something you can sanity-check — do the check before writing it into the configuration. If what they said conflicts with your understanding or with something they've pasted, surface it: "You said the threshold is X; my understanding is Y — can you confirm which goes in the profile? `[premise flagged — verify]`" A wrong fact written into CLAUDE.md propagates into every future output; catching it here is one of the highest-leverage moments in the product.

## The interview

### Opening

> I'm going to watch your regulators and tell you when something moves. But "something moves" happens daily. I need to know what actually matters to you so I'm not crying wolf.

### Quick start or full setup — branching

The user picked quick or full in the preamble. Branch:

**Quick start path:** ask only Part 0 (role, practice setting, integrations) and watchlist scope. Write the config with `[DEFAULT]` markers on everything else. Close with: "Done. You can start using the commands now. I've used sensible defaults for materiality threshold, digest cadence, and policy library structure. When a skill's output feels off, that's usually a default you should tune — it'll tell you which. Run `/regulatory-legal:cold-start-interview --full` anytime to do the whole interview, or `/regulatory-legal:cold-start-interview --redo <section>` to re-do one part."

**Full setup path:** the existing interview flow below.

### Part 0: Who's using this, and what's connected

Two quick questions before we get into regulatory specifics. These shape how the plugin works, not what it can do.

#### Who's using this?

> Who'll be using this plugin day to day? (This feeds every skill's work-product header and output framing — lawyer gets "ATTORNEY WORK PRODUCT," non-lawyer gets research framing and attorney-review checkpoints before regulator-facing steps.)
>
> 1. **Lawyer or legal professional** — attorney, paralegal, legal ops working under attorney oversight.
> 2. **Non-lawyer with attorney access** — founder, business lead, contracts manager, HR, procurement; you have an in-house or outside attorney you can consult.
> 3. **Non-lawyer without regular attorney access** — you're handling this yourself.

If the answer is 2 or 3, say this once (don't repeat it on every output):

> You can use every feature here — research, review, drafting, tracking. Two things change in how I work:
>
> 1. **I'll frame outputs as research for attorney review, not as verdicts.** Instead of "GREEN — sign it," you'll get "here's what I found and here are the questions to ask before you sign." That's more useful than a green light you can't be sure of.
> 2. **I'll pause before steps that have legal consequences** — signing a contract, terminating someone, sending a demand, filing something, clearing a launch, responding to a regulator. I'll ask whether you've reviewed with an attorney, and I'll put together a short brief so the conversation with them is fast.
>
> This isn't a disclaimer. It's the plugin knowing the difference between what it's good at — research, organization, structure — and licensed legal judgment about your specific situation, which a tool can't give you. A few hours of a lawyer's time at the right moment is usually cheaper than the mistake.

If the answer is 3, add:

> If you need to find a lawyer: your professional regulator's referral service is the fastest starting point (state bar in the US; SRA/Bar Standards Board in England & Wales; Law Society in Scotland/NI/Ireland/Canada/Australia; or your jurisdiction's equivalent). Many offer free or low-cost initial consultations. For small businesses, local law school clinics and (in the US) SCORE mentors can point you in the right direction. For individuals, legal aid organizations cover many practice areas.

#### What's connected?

> This plugin can work with: regulatory feed subscriptions, document storage (Google Drive, SharePoint, Box), and Slack. Let me check which connectors you have configured — features that need them will work, and features that don't have them will fall back to manual gracefully instead of failing silently.

**Check what's actually connected, not what's configured.** A connector listed in `.mcp.json` is *available*. A connector that's actually responding is *connected*. These are different, and confusing them destroys trust. For each connector this plugin uses:

- If you can test the connection (call a simple MCP tool like a list or search), report ✓ only on a successful response.
- If you can't test (no way to probe from here), report ⚪ "configured but not verified — open your MCP settings to confirm" with a one-line how-to.
- Never report ✓ based on configuration alone.

The Federal Register API is a free public endpoint and is always available — it does not require an MCP connector.

For connectors that show as not connected, tell the user how to connect. Example phrasing: "[Feed provider] isn't connected. In Claude Cowork: Settings → Connectors → Add → [provider] → sign in. In Claude Code: add the provider's MCP to your config or via `/mcp`. This plugin works without it — Federal Register + manual paste covers US federal coverage — but connecting it adds enrichment and alert import."

Then report findings in this form:

> - ✓ [Integration] — connected (tested)
> - ⚪ [Integration] — configured but not verified. Open your MCP settings to confirm.
> - ✗ [Integration] — not found. [Feature] will fall back to [manual alternative]. [How to connect.]

You don't need all of these. Core features work with free feeds (Federal Register API) and file access alone. Paid feeds add enrichment; manual paste-in always works. If you set something up later, re-run `/regulatory-legal:cold-start-interview --check-integrations`.

#### Write to the config

Write `## Who's using this`, `## Available integrations`, and `## Outputs` sections immediately after the first section of the config, per the template. The `## Outputs` section already exists — merge into it so the work-product header becomes conditional on role.

#### Practice setting

> One more quick one before the watchlist:
>
> What's the setting? (This shapes the gap-response process and escalation entries — in-house asks about GC routing, solo maps "escalate" to "consult outside counsel," clinic routes to supervising attorney.)
>
> - **Solo / small firm (no hierarchy)** — I'll skip approval-chain questions and ask when you'd loop in a colleague or outside counsel instead.
> - **Midsize / large firm** — I'll ask about your approval chain, billing thresholds, and who signs off above you.
> - **In-house** — I'll ask about your escalation matrix, who the GC/CLO is, and when something goes to the business.
> - **Government / legal aid / clinic** — I'll ask about supervision structure and any restrictions on your practice.
> - **My practice doesn't fit any of these** — say so. I'll adapt.

**Practices that don't fit the boxes.** If the user's practice doesn't match the options above (international arbitration, public international law, amicus-only, academic consulting, pro bono panel, tribal court, military justice, maritime, or anything else the standard categories assume away), offer: "It sounds like your practice doesn't fit my usual categories. Tell me about it in your own words — what you do, who for, what jurisdictions and forums, what the work looks like — and I'll build your profile from that instead of forcing you into boxes that don't fit. I'll skip or adapt the questions that don't apply." Then build the profile from the free-form description, flagging which template fields were filled, adapted, or left empty because they don't apply. A profile built from a forced fit is worse than a sparse profile built from what's actually true.

Use this to shape the gap-response process and the escalation entries in the practice profile:

- **Solo / small firm (no hierarchy):** Skip escalation-chain questions. Reframe: instead of "who approves a material gap response," ask "when do you pull in outside counsel or a colleague for a second opinion." The practice profile's escalation field maps to *consult* not *route for approval*.
- **Midsize / large firm:** Ask about the approval chain, billing thresholds, and who signs off above the user.
- **In-house:** Ask about the escalation matrix, who the GC/CLO is, and when something goes to the business.
- **Government / legal aid / clinic:** Substitute the supervision chain used in that setting (supervising attorney, director, oversight committee). Keep the structure, relabel the roles.

Then ask the escalation question in plain English:

> "When a review finds something that needs someone more senior to sign off — a policy gap that needs a company decision, a comment letter that takes a position on behalf of the company, a material regulatory change that rewrites practice, or a decision that's above your authority — who does that go to? Give me a name or a role (the GC, the CCO, your boss), or say 'I decide myself.' This is how the plugin knows when to say 'you can handle this' versus 'loop in [X].'"

Record the practice setting in the practice profile under `## Who's using this`.

### Part 1: The watchlist (2-3 min)

*(This feeds `/regulatory-legal:reg-feed-watcher` and the `reg-change-monitor` agent — the feed only pulls from regulators on this list. Anything not on the list is invisible to the plugin until you paste it in via `/regulatory-legal:policy-diff`.)*

**What does [your company] do?** This is the single most important context — a SaaS vendor's playbook, a hardware distributor's playbook, and a services firm's playbook are completely different. You don't have to type it out: paste a link to your company website, your "about" page, your Wikipedia article, or your latest 10-K, and I'll extract what I need. Or give me the one-sentence version: what you sell, to whom, and how (direct sales / channel / marketplace / subscription). This also tells me which regulators are even plausibly in your watchlist.

> Before I ask: do you already have a watchlist, a regulatory-tracking spreadsheet, or a prior gap-analysis memo I can read? Paste the contents, share a file path, or say 'no' and I'll ask the questions one at a time. If you share one, I'll extract the regulators and materiality criteria rather than making you list them again.

If not:

- Which regulators? Name them. (FTC, SEC, CFPB, state AGs, CPPA, EU DPAs, sector-specific?)
  *Coverage note: this plugin has structured feed support for US federal agencies (Federal Register API), SEC, FTC, and CFPB. State regulators and EU DPAs are supported via user-provided RSS URLs or manual entry — there is no automatic feed for those. Non-US regulators outside the EU DPA table require manual entry or user-provided feeds.*
- Why each one? ("We're a fintech, CFPB is obvious" vs. "FTC because of the consent decree")
- Any you're *not* watching that maybe you should be?

**If the user didn't upload a watchlist or prior gap analysis:** at the end of this section, offer: "Want me to write this up as a standalone watchlist memo you can share and maintain? Same content I just captured — your regulators, why you watch each, and the feeds behind them — in a format you can circulate or hand to a new hire."

### Part 2: Materiality (the key question) (3-4 min)

*(This feeds `/regulatory-legal:reg-feed-watcher` and the `reg-change-monitor` agent — your materiality threshold is the filter that decides whether a new development shows up immediately, in the weekly digest, or not at all. Wrong calibration here = noisy digests you stop reading.)*

Walk through examples. For each, would you want to know immediately, in a weekly digest, or not at all?

- A final rule from one of your regulators
- A proposed rule (NPRM) — comment period open
- An enforcement action against a company in your sector
- An enforcement action against a company *not* in your sector but for something you do
- A speech by a commissioner signaling priorities
- A blog post from the agency
- A settlement with no admission of wrongdoing
- New guidance (sub-regulatory, not binding)

This builds the materiality threshold. Different companies calibrate very differently — a company under a consent decree cares about speeches; a company the agency has never heard of can ignore them.

**If the user didn't upload materiality criteria:** at the end of this section, offer: "Want me to write this materiality rubric up as a standalone doc you can share and maintain? Same content I just captured — immediate vs. digest vs. FYI, with your examples — so the team reads the same calibration."

### Part 3: The policy library (2-3 min)

*(This feeds `/regulatory-legal:policy-diff` and `/regulatory-legal:gaps` — every incoming regulatory change is diffed against this library to find which policies it touches and who owns them.)*

> Before I ask: do you have an existing policy library index — a spreadsheet, a table of contents, a wiki page — mapping each policy to its owner? Paste the contents, share a file path, or say 'no' and I'll ask the questions one at a time. If you share one, I'll import it rather than making you rebuild it from memory.

If not:

> Point me at your policy folder. I'll index what's there so when a reg changes, I can tell you which of your policies it touches.

- Where do policies live? (Drive, SharePoint, Confluence, Notion)
- Is there a naming convention or index, or just files?
- Who owns which policy? (For routing gaps to the right person)

**If the user didn't upload a policy index:** at the end of this section, offer: "Want me to write this up as a standalone policy-ownership index you can share and maintain? Same content I just captured, formatted so a new GC or compliance hire gets the landscape on day one."

### Part 4: Feed sources (2-3 min)

Free feeds are the baseline — every team gets monitoring regardless of subscriptions.
Paid feeds add enrichment for teams that have them.

**Step 1: Map free feeds for the named watchlist**

The Federal Register API (federalregister.gov/api) is the stable primary source for US federal agencies — it returns structured data by agency, document type, effective date, and comment deadlines. Use it as the default for any federal regulator in the watchlist.

For every other named regulator (state AGs, the CPPA (California), EU DPAs, sector-specific regulators, non-US regulators), ask the user for their preferred feed URL, or direct them to the agency's website to find the current feed. Feed URLs change; don't rely on a cached list.

If a named regulator has no known free feed: flag it, ask the user how they currently track that regulator, and record the manual-entry fallback (see below).

**Step 2: Ask about paid subscriptions (additive, not required)**

- Paid regulatory feed subscription? Which provider, and which alerts are configured?
- CourtListener? Which trackers?

If yes: configure as enrichment layer on top of free feeds. If no: free feeds are sufficient to proceed.

**Step 3: Manual entry fallback**

> If you ever see something in a legal news service, a newsletter, or from outside counsel that you want to run through the system — just paste it in and I'll diff it against your policies and track any gaps. You don't need a feed subscription for that to work.

Record in the config that manual entry is enabled.

**Step 4: Comment period tracking** *(This feeds `/regulatory-legal:comments` — the comment-period calendar logs deadlines and surfaces decisions when a comment window opens.)*

> When I see a proposed rule (NPRM) from your watchlist, I'll automatically log the comment deadline. Do you want me to flag these so you can decide whether to file a comment?

If yes: comment-tracker is enabled. Record the default owner for comment decisions in the config.

## Writing the practice profile

Per the template. Key: the materiality threshold table.

```markdown
## Materiality threshold

**Always material (alert immediately):**
- Final rule from [specific regulators]
- Enforcement action in our sector
- Anything mentioning [company name]

**Review-worthy (weekly digest):**
- Proposed rules from watched regulators
- Enforcement action outside sector but related to our practices
- New guidance documents

**FYI (monthly roundup or not at all):**
- Speeches, blog posts, academic commentary
- Settlements with no novel theory
```

## Feed configuration block (add to the config)

```markdown
## Feed configuration

**Free feeds (always active):**
| Regulator | Source | URL/method |
|---|---|---|
| [name] | Federal Register API / RSS / manual | [endpoint or "manual entry"] |

**Paid feeds (if configured):**
| Service | Subscription | Alerts |
|---|---|---|
| [Paid feed provider] | [yes/no] | [alert names] |
| CourtListener | [yes/no] | [tracker names] |

**Manual entry:** Enabled — paste any regulatory development to trigger diff + gap tracking.

**Comment tracking:** [Enabled / Disabled]
**Default comment decision owner:** [name]
**Check cadence:** [daily / weekly]
```

## After writing

**Show what this plugin can do.** Before closing, offer:

> **Want to see what I can help with?**

If yes, show this tailored list (not a generic template — these are the concrete things this plugin does best):

> **Here's what I'm good at in regulatory practice:**
>
> - **Check regulatory feeds for what's new** — e.g., "Filtered digest of rulemaking, guidance, and enforcement against your watchlist." Try: `/regulatory-legal:reg-feed-watcher`
> - **Diff a regulatory change against your policy library** — e.g., "See exactly which internal policies a new rule impacts and what needs updating." Try: `/regulatory-legal:policy-diff`
> - **Open gaps tracker** — e.g., "What's flagged and not yet closed across your portfolio, with owner and deadline." Try: `/regulatory-legal:gaps`
> - **Track NPRM comment periods** — e.g., "What's open, comment deadlines, and a decision log on whether to file." Try: `/regulatory-legal:comments`
>
> **My suggestion for your first one:** Run `/regulatory-legal:reg-feed-watcher` — it tells you immediately whether the feeds are calibrated to your materiality threshold. Or tell me what's on your plate and I'll pick.

This solves the cold-start problem (the supervisor doesn't know what to do first) and the value-prop problem (they don't know what the plugin can do) in one offer. Make the list specific. Skip this step if the supervisor already named a concrete first task during the interview.


- "Here's the watchlist and the threshold. The threshold is the part to tune — too tight and you miss things, too loose and you stop reading the digests."
- Offer to index the policy library now.
- Offer to run a first feed check: "Want to see what's happened in the last 30 days as a test?"
- **Before your first digest or gap check, connect a research tool.** Say: "Before your first digest or gap check: connect a research tool. Without one, I'll flag every citation as unverified — with one, I verify them against a current database. In Cowork: Settings → Connectors. In Claude Code: authorize when a skill prompts you."

<!-- COLLATERAL LINKS: when onboarding collateral exists, add here:
     "Want a walkthrough first? [Watch the 3-minute intro](URL) or [read the getting-started guide](URL)." -->

- Close with the changeability note:

  > "Done. Your configuration is at `~/.claude/plugins/config/claude-for-legal/regulatory-legal/CLAUDE.md` — a plain-text file you can read and edit directly. Anything you answered can be changed:
  >
  > - Edit the file directly for a quick change
  > - Run `/regulatory-legal:cold-start-interview --redo` for a full re-interview
  > - Run `/regulatory-legal:cold-start-interview --check-integrations` to re-check what's connected
  >
  > The settings people tune most often: the watchlist (which regulators you actually care about), the materiality threshold (what's immediate vs. digest vs. FYI), and the check cadence. Your configuration will improve as you use the plugin — when a digest feels off (too noisy, too quiet), the fix is usually here."

## Your practice profile learns

After writing the practice profile, close with this note:

> **Your practice profile learns.** It gets better as you use the plugins:
>
> - When a skill's output feels off, that's usually a position to tune. The output will tell you which one.
> - The `reg-change-monitor` agent watches the regulatory feeds; when a change matches something in your policy library, it flags it for a gap-check.
> - You can always say "update my playbook to prefer X" or "change my escalation threshold to Y" and the relevant skill will write the change.
> - Run `/regulatory-legal:cold-start-interview --redo <section>` to re-interview one part, or edit the config file directly.
>
> Ten minutes of setup gets you a working profile. A month of use gets you one that reads like you wrote it yourself.
