---
name: matter-workspace
description: Manage matter workspaces — create, list, switch, close, or detach the active matter (practice-level). Use when working across multiple clients or matters and you need to keep one engagement's context separate from another, or when a substantive skill needs to know which matter it's working in.
argument-hint: "<new | list | switch | close | none> [slug]"
---

# /matter-workspace

Practitioners work across multiple clients and matters. A matter workspace keeps one client or engagement's context separate from every other. This skill manages those workspaces.

## Subcommands

- `/regulatory-legal:matter-workspace new <slug>` — create a new matter workspace, run a short intake, write `matter.md`
- `/regulatory-legal:matter-workspace list` — list matters with status and active flag
- `/regulatory-legal:matter-workspace switch <slug>` — set the active matter
- `/regulatory-legal:matter-workspace close <slug>` — archive a matter (move to `~/.claude/plugins/config/claude-for-legal/regulatory-legal/matters/_archived/`, never delete)
- `/regulatory-legal:matter-workspace none` — detach from any active matter, work at practice-level only

## Instructions

1. Read `~/.claude/plugins/config/claude-for-legal/regulatory-legal/CLAUDE.md` — confirm the `## Matter workspaces` section is populated. If `Enabled` is `✗`, tell the user: "Matter workspaces are off — you're configured as an in-house practice with one client, so the plugin works from practice-level context automatically. If you actually work across multiple clients, re-run `/regulatory-legal:cold-start-interview --redo` and select a private-practice setting. Otherwise, you don't need `/matter-workspace` at all." Don't error — the disabled state is the expected one for in-house users.
2. Use the file-management logic below.
3. Dispatch on the first token of `$ARGUMENTS`:
   - `new` → run the intake interview, write `~/.claude/plugins/config/claude-for-legal/regulatory-legal/matters/<slug>/matter.md`, seed `history.md` and `notes.md`.
   - `list` → enumerate `~/.claude/plugins/config/claude-for-legal/regulatory-legal/matters/*/matter.md`, print a table, mark the active matter.
   - `switch` → update the `Active matter:` line in the practice-level CLAUDE.md.
   - `close` → move `~/.claude/plugins/config/claude-for-legal/regulatory-legal/matters/<slug>/` to `~/.claude/plugins/config/claude-for-legal/regulatory-legal/matters/_archived/<slug>/`, log the close date in `history.md`.
   - `none` → set `Active matter:` to `none — practice-level context only`.
4. Show the user what changed and confirm before writing.

## Notes

- The skill never reads across matters unless `Cross-matter context` is `on` in the practice-level CLAUDE.md.
- Archiving is not deletion — closed matters remain readable for retention/conflicts purposes.
- Slugs are lowercase with hyphens. If a slug is reused across archived and active, the archived one is preserved under `_archived/<slug>/`.

---

Multi-client practitioners (private practice — solo, small firm, large firm) work across many matters. Context from one must not leak into another. This skill is the thin file-management layer that makes that true.

**Default state is off.** In-house users never see this — they run at practice-level only. Matter workspaces turn on at cold-start for private-practice users, or by editing `## Matter workspaces` in the practice-level CLAUDE.md. If `Enabled` is `✗`, this skill does not run; it explains the disabled state and suggests `/regulatory-legal:cold-start-interview --redo` for users who actually need matter isolation.

## Storage layout

All matter data lives under:

```
~/.claude/plugins/config/claude-for-legal/regulatory-legal/
├── CLAUDE.md                       # practice-level practice profile
└── matters/
    ├── <slug>/
    │   ├── matter.md               # client, counterparty, matter type, key facts, overrides
    │   ├── history.md              # dated log of events, decisions, drafts, reviews
    │   ├── notes.md                # free-form working notes
    │   └── outputs/                # skill outputs for this matter (optional subfolder)
    └── _archived/
        └── <slug>/                 # closed matters — readable but not active
```

Slugs are lowercase with hyphens. Examples: `acme-msa-2026`, `zenith-renewal`, `vendor-xyz-nda`.

## Active matter is in the practice CLAUDE.md

The `Active matter:` line under `## Matter workspaces` in the practice-level CLAUDE.md is the single source of truth. Switching a matter edits that line. No separate state file.

## Subcommand logic

### `new <slug>`

1. Confirm slug is not already present in `matters/<slug>/` or `matters/_archived/<slug>/`. If reused, ask the user to pick a different slug.
2. Run the intake interview:
   - **Client** (the party we represent, or the internal business unit if in-house)
   - **Counterparty** (the other side — may be multiple)
   - **Matter type** (read the plugin's practice profile for typical categories; for regulatory-legal: rulemaking | comment period | gap remediation | agency inquiry | enforcement response | standing topic | other)
   - **Confidentiality level** (standard | heightened | clean-team — heightened prompts extra care in cross-matter settings)
   - **Key facts** (2–5 sentences: what this matter is about, who the stakeholders are, what's at stake)
   - **Matter-specific overrides to the practice playbook** (e.g., "client requires 24-month LoL cap not 12", "counterparty is a strategic partner — relationship-preserving tone")
   - **Related matters** (slugs of any connected matters)
3. Write `matters/<slug>/matter.md` using the template below.
4. Seed `matters/<slug>/history.md` with a single "Opened" entry.
5. Create an empty `matters/<slug>/notes.md`.
6. Do **not** auto-switch to the new matter. Ask: "Want to switch to `<slug>` now? (`/regulatory-legal:matter-workspace switch <slug>`)"

### `list`

Enumerate `matters/*/matter.md`. Read each file's front-matter or first few lines to extract status. Print a table:

| Slug | Client | Matter type | Status | Opened | Active |
|---|---|---|---|---|---|

Mark the currently-active matter with `*`. Include `_archived/*` under a separate "Archived" heading if any exist.

### `switch <slug>`

1. Confirm `matters/<slug>/matter.md` exists. If not, offer `/regulatory-legal:matter-workspace new <slug>`.
2. Edit the `Active matter:` line in the practice-level CLAUDE.md to `Active matter: <slug>`.
3. Show the user the matter.md summary so they can confirm they're on the right matter.

### `close <slug>`

1. Confirm `matters/<slug>/` exists.
2. Append a "Closed" entry to `matters/<slug>/history.md` with today's date.
3. Move `matters/<slug>/` → `matters/_archived/<slug>/`.
4. If the closed matter was the active matter, set `Active matter:` to `none — practice-level context only`.

### `none`

Set `Active matter:` in the practice-level CLAUDE.md to `none — practice-level context only`. Confirm with the user.

## `matter.md` template

```markdown
[WORK-PRODUCT HEADER — per plugin config ## Outputs — differs by role; see `## Who's using this` in the practice-level CLAUDE.md]

# Matter: [Client] — [short description]

**Slug:** [slug]
**Opened:** [YYYY-MM-DD]
**Status:** active
**Confidentiality:** [standard / heightened / clean-team]

---

## Parties

**Client:** [name]
**Counterparty:** [name(s)]

## Matter type

[vendor MSA | customer agreement | NDA | SaaS subscription | amendment | renewal | other — with one-line rationale]

## Key facts

[2–5 sentences. What this matter is about. Who the stakeholders are. What's at stake. What makes it different from the default playbook.]

## Matter-specific overrides

*Any deviation from the practice-level playbook that applies to this matter and only this matter.*

- [e.g., "LoL cap: client requires 24 months, not house standard 12."]
- [e.g., "Tone: relationship-preserving — counterparty is a strategic partner."]
- [e.g., "Governing law: must be English law, not Delaware."]

## Related matters

- [slug — one line why related]

## Notes on confidentiality

[If heightened or clean-team, describe why. Who may see matter files. Whether cross-matter context is permissible even if globally on.]
```

## `history.md` seed

```markdown
# History: [Client] — [short description]

Append-only event log. Most recent at top.

---

## [YYYY-MM-DD] — Matter opened

Intake completed. Slug: `[slug]`. Status: active.
[Any initial context worth preserving beyond matter.md — e.g., "Opened in response to inbound MSA draft from [counterparty]."]
```

## Cross-matter context

The practice-level CLAUDE.md has a `Cross-matter context:` flag. When it's `off` (the default), a skill working in matter A **never reads** files in `matters/B/` for any other `B`. Period. This is the confidentiality guarantee the setting exists to provide.

When it's `on`, a skill may read files across matter folders only when the user explicitly asks it to (e.g., "compare our position on liability caps across the last five vendor matters"). Even when `on`, the default is to load only the active matter unless the user asks for a cross-matter view.

## What this skill does not do

- **Run a conflicts check.** Conflicts are the practitioner's/firm's job; the intake captures what the user declares.
- **Enforce retention.** Closing archives a matter; it does not delete. Retention policy is out of scope.
- **Auto-route outputs.** The substantive skill decides where to write; this skill tells it *which folder* is active, not what to put in it.
- **Decide whether cross-matter is appropriate.** It reads the flag and obeys.
